# Product Management Plugin

A product management plugin primarily designed for [Cowork](https://claude.com/product/cowork), Anthropic's agentic desktop application — though it also works in Claude Code. Covers the full PM workflow: writing feature specs, managing roadmaps, communicating with stakeholders, synthesizing user research, analyzing competitors, and tracking product metrics.

## Installation

```
claude plugin marketplace add anthropics/knowledge-work-plugins
claude plugin install product-management@knowledge-work-plugins
```

## What It Does

This plugin gives you an AI-powered product management partner that can help with:

- **Feature Specs & PRDs** — Generate structured product requirements documents from a problem statement or feature idea. Includes user stories, requirements prioritization, success metrics, and scope management.
- **Roadmap Planning** — Create, update, and reprioritize your product roadmap. Supports Now/Next/Later, quarterly themes, and OKR-aligned formats with dependency mapping.
- **Stakeholder Updates** — Generate status updates tailored to your audience (executives, engineering, customers). Pulls context from connected tools to save you the weekly update grind.
- **User Research Synthesis** — Turn interview notes, survey data, and support tickets into structured insights. Identifies themes, builds personas, and surfaces opportunity areas with supporting evidence.
- **Competitive Analysis** — Research competitors and generate briefs with feature comparisons, positioning analysis, and strategic implications.
- **Metrics Review** — Analyze product metrics, identify trends, compare against targets, and surface actionable insights.
- **Product Brainstorming** — Explore problem spaces, generate ideas, and stress-test product thinking with a sharp sparring partner. Supports divergent ideation, assumption testing, and strategy exploration using frameworks like How Might We, Jobs-to-be-Done, First Principles, and Opportunity Solution Trees.

## Commands

| Command | What It Does |
|---|---|
| `/write-spec` | Write a feature spec or PRD from a problem statement |
| `/roadmap-update` | Update, create, or reprioritize your roadmap |
| `/stakeholder-update` | Generate a stakeholder update (weekly, monthly, launch) |
| `/synthesize-research` | Synthesize user research from interviews, surveys, and tickets |
| `/competitive-brief` | Create a competitive analysis brief |
| `/metrics-review` | Review and analyze product metrics |
| `/brainstorm` | Brainstorm a product idea, problem space, or strategic question with a thinking partner |

## Skills

| Skill | What It Covers |
|---|---|
| `feature-spec` | PRD structure, user stories, requirements categorization, acceptance criteria |
| `roadmap-management` | Prioritization frameworks (RICE, MoSCoW), roadmap formats, dependency mapping |
| `stakeholder-comms` | Update templates by audience, risk communication, decision documentation |
| `user-research-synthesis` | Thematic analysis, affinity mapping, persona development, opportunity sizing |
| `competitive-analysis` | Feature comparison matrices, positioning analysis, win/loss analysis |
| `metrics-tracking` | Product metrics hierarchy, goal setting (OKRs), dashboard design, review cadences |
| `product-brainstorming` | Brainstorming modes (problem exploration, solution ideation, assumption testing, strategy), PM frameworks, session structure, thinking partner behaviors |

## Example Workflows

### Writing a PRD

```
You: /write-spec
Claude: What feature or problem are you speccing out?
You: We need to add SSO support for enterprise customers
Claude: [Asks about target users, constraints, success metrics]
Claude: [Generates full PRD with problem statement, user stories, requirements, success metrics, open questions]
```

### Preparing a Stakeholder Update

```
You: /stakeholder-update
Claude: What type of update? (weekly, monthly, launch, ad-hoc)
You: Weekly update for the exec team
Claude: [Pulls context from project management tool, chat, and docs]
Claude: [Generates executive summary with progress, decisions, risks, and next milestones]
```

### Synthesizing User Research

```
You: /synthesize-research
Claude: What research do you want to synthesize? You can paste interview notes, upload files, or I can pull from connected sources.
You: [Pastes 8 interview transcripts]
Claude: [Identifies themes, patterns, and insights across interviews]
Claude: [Generates synthesis with key findings, personas, opportunity areas, and evidence]
```

### Brainstorming a Product Idea

```
You: /brainstorm Should we add AI-powered search to our product?
Claude: Before we jump to AI search — what problem are your users hitting with search today?
You: They can't find things. Support tickets about "can't find X" are our #2 category.
Claude: That's a discovery problem, not necessarily a search technology problem. Let me push on this...
Claude: [Explores whether the issue is search quality, information architecture, or content discoverability]
Claude: [Generates 5 distinct approaches ranging from better taxonomy to AI search to guided navigation]
Claude: [Challenges assumptions, suggests cheapest experiment to test the riskiest one]
```

### Competitive Analysis

```
You: /competitive-brief
Claude: Which competitor(s) or feature area do you want to analyze?
You: Compare our onboarding flow to [competitor A] and [competitor B]
Claude: [Researches competitor onboarding approaches]
Claude: [Generates brief with feature comparison, strengths/weaknesses, and strategic implications]
```

## Data Sources

> If you see unfamiliar placeholders or need to check which tools are connected, see [CONNECTORS.md](CONNECTORS.md).

Connect your project management and communication tools for the best experience. Without them, provide context manually.

**Included MCP connections:**
- Chat (Slack) for team context and stakeholder threads
- Project tracker (Linear, Asana, monday.com, ClickUp, Atlassian) for roadmap integration, ticket context, and status tracking
- Knowledge base (Notion) for existing specs, research, and meeting notes
- Design (Figma) for design context and handoff
- Product analytics (Amplitude, Pendo) for usage data, metrics, and behavioral analysis
- User feedback (Intercom) for support tickets, feature requests, and user conversations
- Meeting transcription (Fireflies) for meeting notes and discussion context

**Additional options:**
- See [CONNECTORS.md](CONNECTORS.md) for alternative tools in each category
